# Daily brief on Claude Managed Agents

A scheduled deployment, not an app: there is no long-running process in this quickstart. `agents/daily-brief/` holds six resource files that `ant apply` reconciles (agent, environment, two memory stores, vault, deployment). `ant apply` manages the vault container but never its contents, so `agents/setup.sh` adds the two credentials with `ant beta:vaults:credentials create` and writes the vault's ID into `deployment.md`'s `vault_ids` (a deployment takes vault IDs, not a file reference). Each scheduled run is a fresh session: it reads `/mnt/memory/preferences/preferences.md` (read-only store), reads and writes `/mnt/memory/state/` (bookmarks, ledger, notes, run records), calls Slack with `curl` and a vault-substituted `$SLACK_BOT_TOKEN`, and reads GitHub through the MCP server with a read-only token from the same vault.

```
cron (deployment.md) ──▶ session ──▶ agent.md run steps
                           │  resources: preferences (ro), state (rw)
                           │  vault: SLACK_BOT_TOKEN (env var, slack.com only), GitHub static_bearer
                           │  budget: $5 per run
                           ▼
        Slack conversations.history / chat.postMessage (curl)     GitHub MCP (read-only)
```

Needs `ant` 2.0 or later and `jq`.

## When the user asks to set this up, get it working, or debug it

1. **Invoke `/claude-api` first.** It loads the Managed Agents reference (deployments, memory stores, vaults, webhooks, permission policies). Use it as the source of truth for any field you edit. Don't guess field names.
2. **Walk the README's Quickstart in order.** Slack app (the one-click link) and its bot token, GitHub read-only token, `.env`, `agents/setup.sh`, `preferences.md` plus `scripts/seed-preferences.sh`, `scripts/run.sh`, unpause.
3. **Check a run with `scripts/run.sh`**, not by waiting for the schedule. It prints `session.error` events (an unreadable source shows up there, e.g. `mcp_authentication_failed_error` naming `github`), the agent's last message, and the run records in the state store. `ant beta:sessions connect <id>` follows a run live.
4. **Common failures and what they mean:**
   - `mcp_egress_blocked_error` when a run starts: `environment.yaml` lost `allow_mcp_servers: true`.
   - `400 invalid value for string field amount`: the budget amount must be a quoted string, in cents.
   - `ant apply` plans 3 resources instead of 5: memory stores in `deployment.md` must be `- path: ./memory_store_x.yaml` entries, not `memory_store_id: ./...`.
   - Slack `not_authed`: no vault attached (`vault_ids` empty in `deployment.md`; re-run `agents/setup.sh`) or the credential's `allowed_hosts` does not include `slack.com`. `invalid_auth`: wrong token. `not_in_channel`: invite the bot.
   - `ant apply` says it cannot tell what kind of resource `vault.yaml` is: the file lost its `type: vault` line, or `ant` is older than 2.0.
   - Run record says `status: held`: the post could not reach the destination. Nothing else in state changed, by design.
   - The agent starts hunting for tokens or writes workarounds into `notes.md`: the run steps forbid both. If you edit the steps, keep those two rules.
   - Keep `web_search` and `web_fetch` disabled in `agent.md`: they run outside the sandbox, so `environment.yaml`'s allowlist does not apply to them.
5. **Keep the deployment paused while testing** (`agents/setup.sh` pauses it on creation; manual runs work while paused). `scripts/reset-state.sh` empties the state store afterwards; `scripts/teardown.sh` removes all six resources.

## Conventions

- Resource files are commented for a first-time reader. Keep the comments in sync when you change a field.
- The "Create the Slack app" link in README.md is `slack/manifest.yaml` URL-encoded. After editing the manifest, regenerate it with the one-liner in the HTML comment above the link in README.md and paste it in.
