# Daily brief: a scheduled agent that tells you what changed

An agent that briefs you every weekday morning. It reads your Slack channels and GitHub pull requests, works out what you would act on today, and posts one short brief to a Slack channel. It runs on [Claude Managed Agents](https://platform.claude.com/docs/en/managed-agents/overview) as a [scheduled deployment](https://platform.claude.com/docs/en/managed-agents/scheduled-deployments), so there is no server to keep alive: the agent, its sandbox, its schedule, its memory, its spending cap and its credential vault are six files applied with [`ant apply`](https://platform.claude.com/docs/en/cli-sdks-libraries/cli/apply).

Most of the design is about failing well when nobody is watching. Each source has a bookmark, so a late or skipped run loses nothing. A ledger stops it repeating yesterday's items. A source it could not read is reported as unreadable, never as a quiet day. The post is confirmed before anything is recorded. Your preferences live in a store the agent reads every run and cannot edit.

## Quickstart

You need the [`ant` CLI](https://platform.claude.com/docs/en/cli-sdks-libraries/cli) (2.0 or later) signed in with `ant auth login` or an `ANTHROPIC_API_KEY`, plus `jq`.

1. **Create the Slack app** (one click, then Install to Workspace):

   <!-- This link is slack/manifest.yaml, URL-encoded. After editing the manifest, regenerate it with:
        echo "https://api.slack.com/apps?new_app=1&manifest_yaml=$(jq -rRs @uri slack/manifest.yaml)" -->
   [Create the Slack app](https://api.slack.com/apps?new_app=1&manifest_yaml=display_information%3A%0A%20%20name%3A%20Daily%20brief%0A%20%20description%3A%20Posts%20one%20short%20brief%20each%20weekday%20morning.%0Afeatures%3A%0A%20%20bot_user%3A%0A%20%20%20%20display_name%3A%20Daily%20brief%0A%20%20%20%20always_online%3A%20false%0A%20%20app_home%3A%0A%20%20%20%20home_tab_enabled%3A%20false%0A%20%20%20%20messages_tab_enabled%3A%20true%0A%20%20%20%20messages_tab_read_only_enabled%3A%20true%0Aoauth_config%3A%0A%20%20scopes%3A%0A%20%20%20%20bot%3A%0A%20%20%20%20%20%20-%20channels%3Ahistory%0A%20%20%20%20%20%20-%20chat%3Awrite%0Asettings%3A%0A%20%20org_deploy_enabled%3A%20false%0A%20%20socket_mode_enabled%3A%20false%0A%20%20token_rotation_enabled%3A%20false%0A)

   Copy the **Bot User OAuth Token** (`xoxb-...`) from OAuth & Permissions. In Slack, `/invite @Daily brief` into each channel it should read and into the channel it should post to. Those invitations are the bot's only access.

2. **Create a GitHub token**: a [fine-grained personal access token](https://github.com/settings/personal-access-tokens/new) with read-only access (Contents: read, Pull requests: read) to the repositories you want covered. Keep it read-only: the agent runs every GitHub tool without asking.

3. **Set up**:

   ```bash
   cp .env.example .env        # put the two tokens in it
   agents/setup.sh
   ```

   One `ant apply` creates the agent, environment, memory stores, vault and deployment in your workspace; the script then adds the two credentials to the vault (no secret ever passes through `ant apply`), attaches the vault to the deployment, and pauses the schedule.

4. **Write your preferences**: the agent reads `/preferences.md` from the read-only `preferences` store at the start of every run, and `ant apply` creates the store but not the file.

   ```bash
   cp preferences.example.md preferences.md    # who you are, your channel IDs, repositories, destination channel, length cap
   scripts/seed-preferences.sh preferences.md
   ```

   Later edits take effect on the next run: change the file and seed it again.

5. **Try a run**: `scripts/run.sh` starts one now, waits, and prints the agent's last message, any source it could not read, and the run record it wrote. When a run looks right, turn the schedule on:

   ```bash
   ant beta:deployments unpause --deployment-id <the depl_ id setup printed>
   ```

## How a run works

The run steps are the body of [`agents/daily-brief/agent.md`](agents/daily-brief/agent.md) and are worth reading in full. In short:

1. Read `preferences.md` fresh. If it says stop, stop.
2. Read the state: `bookmarks.json` (where each source was last read), `ledger.md` (what was already reported), `notes.md`, and the last run record.
3. Read each source from ten minutes before its bookmark. A source that fails keeps its bookmark and is named in the brief as unreadable.
4. Decide: an item earns a line only if you would act on it today.
5. Verify every item against its live source just before posting.
6. Write the brief inside the length cap, with one line for gaps.
7. Look for today's edition before posting, post, and read Slack's response body (`"ok": true` and a `ts`) before counting it as posted.
8. Only then move the bookmarks, add ledger lines, and write `runs/<date>.md`.

Slack is called from the sandbox shell with `curl`. The bot token is a [vault](https://platform.claude.com/docs/en/managed-agents/vaults) credential: the agent sees a placeholder in `$SLACK_BOT_TOKEN`, and the real token is substituted at egress on requests to `slack.com` only. GitHub goes through its MCP server with the read-only token from the same vault.

## Files

```
agents/daily-brief/agent.md          model and tools in frontmatter, the run steps as the body
agents/daily-brief/deployment.md     schedule, time zone, budget, vault and memory stores; the first message as the body
agents/daily-brief/environment.yaml  the sandbox's network allowlist
agents/daily-brief/memory_store_*.yaml  your preferences (read-only to the agent) and the agent's state
agents/daily-brief/vault.yaml        the vault that holds the Slack and GitHub credentials (the container; credentials are added by setup.sh)
agents/setup.sh                      applies all of the above, adds the credentials, attaches the vault
preferences.example.md               starting point for preferences.md
scripts/run.sh                       start a run now and show what happened
scripts/seed-preferences.sh          write preferences.md into the preferences store
scripts/reset-state.sh               empty the state store after test runs
scripts/teardown.sh                  remove everything setup.sh created
slack/manifest.yaml                  the Slack app (two scopes: channels:history, chat:write)
claude-lock.json                     resource IDs, written by ant apply (git-ignored here)
```

## Things worth knowing

- **Dry run.** Set the `state` store to `access: read_only` in `deployment.md` and apply. The agent then posts nothing, prints the brief in its final message, and cannot move a bookmark.
- **Cost.** On a busy day (two channels and two repositories with around 140 messages and 25 pull requests between them) a run cost about $1.50 on Claude Opus 5 and about $1.00 on Claude Sonnet 5 in our tests; a run that finds every source unreadable costs $0.15 to $0.30. Doubling the sources added roughly a third, not double. Those tests were run before the default model moved to Claude Sonnet 5.5, and `scripts/run.sh` prints each run's cost, so check your own. Change `model:` in `agent.md` to trade depth for cost.
- **Budget.** `deployment.md` caps each run at $5.00 (`amount: "500"` is cents, as a string). A run that reaches it pauses rather than fails, which from the channel looks like silence, so check the deployment's runs in the Console if a brief goes missing. Tighten it after a week of real runs.
- **Time zone.** The cron fires in the `timezone` from `deployment.md`, and the first message tells the agent which zone to use for dates. Change both together.
- **After testing**, `scripts/reset-state.sh` empties the state store so the first real run starts clean. `scripts/teardown.sh` removes all six resources when you are done with the quickstart.
- **Private channels** need the `groups:history` scope added to `slack/manifest.yaml`. Read the security notes first.

## Security notes

The agent reads text other people wrote, and any of it can try to steer the agent. What limits the damage:

- **The GitHub token is the control on GitHub.** It is read-only, so a planted instruction cannot write to a repository even though every GitHub tool runs without approval.
- **The agent cannot edit your rules.** `preferences` is mounted read-only at the filesystem level. Treat `proposals.md` as untrusted text when you review it.
- **Slack posting is limited by membership, not by scope.** The bot token can post to any channel the bot is in, and it has to be in your source channels to read them. The run steps tell the agent to post only the brief and only to the destination, but that is a prompt rule. Keep the bot out of channels it does not need, and if your source channels are sensitive, use two Slack apps: a read-only one for sources and a `chat:write` one invited only to the destination, as two vault credentials.
- **The sandbox reaches only `slack.com` and the GitHub MCP server** (`environment.yaml`), and the toolset's `web_search` and `web_fetch`, which run outside the sandbox and are not bound by that allowlist, are disabled in `agent.md`. Together that leaves injected text no route out except the destination channel.
